# Building Powerful Agents with the Claude Agent SDK

Recipes for building agents with the [Claude Agent SDK](https://github.com/anthropics/claude-agent-sdk-python), from core SDK fundamentals to multi-agent orchestration and production deployment.

## Getting Started

#### 1. Install uv, [node](https://nodejs.org/en/download/), and the Claude Code CLI (if you haven't already)

```curl -LsSf https://astral.sh/uv/install.sh | sh```

```npm install -g @anthropic-ai/claude-code```

The `npm` step is optional unless a notebook lists the separate CLI install in its own prerequisites: the `claude-agent-sdk` package bundles the CLI.

#### 2. Clone and set up the project

```git clone https://github.com/anthropics/claude-cookbooks.git```

```cd claude-cookbooks/claude_agent_sdk```

```uv sync```

The uv environment gives you one kernel every notebook runs on. Notebooks whose first cell installs their own requirements also run on any other kernel.

#### 3. Register venv as Jupyter kernel so that you can use it in the notebooks

```uv run python -m ipykernel install --user --name="cc-sdk-tutorial" --display-name "Python (cc-sdk-tutorial)"```

#### 4. Claude API Key
1. Visit [platform.claude.com](https://platform.claude.com/dashboard)
2. Sign up or log in to your account
3. Click on "Get API keys"
4. Copy the key and paste it into your `.env` file as ```ANTHROPIC_API_KEY=```

#### 5. GitHub Token for recipe 02
If you plan to work through recipe 02, the Observability Agent:
1. Get a GitHub Personal Access Token [here](https://github.com/settings/personal-access-tokens/new)
2. Select "Fine-grained" token with default options (public repos, no account permissions)
3. Add it to your `.env` file as `GITHUB_TOKEN="<token>"`
4. Ensure [Docker](https://www.docker.com/products/docker-desktop/) is running on your machine

#### 6. Optional: import the companion agent modules
To use the foundations recipes' companion code outside the notebooks, run Python from the `claude_agent_sdk/` directory so the companion packages resolve as imports.

## What You'll Learn

Through the foundations sequence, you'll be exposed to:
- **Core SDK fundamentals** with `query()` and the `ClaudeSDKClient` & `ClaudeAgentOptions` interfaces in the Python SDK
- **Tool usage patterns** from basic WebSearch to complex MCP server integration
- **Multi-agent orchestration** with specialized subagents and coordination
- **Enterprise features** by leveraging hooks for compliance tracking and audit trails
- **External system integration** via Model Context Protocol (MCP)

Note: These recipes assume you have some level of familiarity with Claude Code. Ideally, if you have been using Claude Code to supercharge your coding tasks and would like to leverage its raw agentic power for tasks beyond Software Engineering, these recipes will help you get started.

## Foundations Sequence

The foundations sequence takes you on a journey from basic agent implementation to sophisticated multi-agent systems capable of handling real-world complexity. Each recipe builds upon the previous one, introducing new concepts and capabilities while maintaining practical, production-ready implementations.

### [00: The One-Liner Research Agent](00_The_one_liner_research_agent.ipynb)

Start your journey with a simple yet powerful research agent built in just a few lines of code. This notebook introduces core SDK concepts and demonstrates how the Claude Agent SDK enables autonomous information gathering and synthesis.

**Key Concepts:**
- Basic agent loops with `query()` and async iteration
- WebSearch tool for autonomous research
- Multimodal capabilities with the Read tool
- Conversation context management with `ClaudeSDKClient`
- System prompts for agent specialization

**Companion code:** [`research_agent/`](research_agent/)

### [01: The Chief of Staff Agent](01_The_chief_of_staff_agent.ipynb)

Build a comprehensive AI Chief of Staff for a startup CEO, showcasing advanced SDK features for production environments. This notebook demonstrates how to create sophisticated agent architectures with governance, compliance, and specialized expertise.

**Key Features Explored:**
- **Memory & Context:** Persistent instructions with CLAUDE.md files
- **Output Styles:** Tailored communication for different audiences
- **Plan Mode:** Strategic planning without execution for complex tasks
- **Custom Slash Commands:** User-friendly shortcuts for common operations
- **Hooks:** Automated compliance tracking and audit trails
- **Subagent Orchestration:** Coordinating specialized agents for domain expertise
- **Bash Tool Integration:** Python script execution for procedural knowledge and complex computations

**Companion code:** [`chief_of_staff_agent/`](chief_of_staff_agent/)

### [02: The Observability Agent](02_The_observability_agent.ipynb)

Expand beyond local capabilities by connecting agents to external systems through the Model Context Protocol. Transform your agent from a passive observer into an active participant in DevOps workflows.

**Advanced Capabilities:**
- **Git MCP Server:** 13+ tools for repository analysis and version control
- **GitHub MCP Server:** 100+ tools for complete GitHub platform integration
- **Real-time Monitoring:** CI/CD pipeline analysis and failure detection
- **Intelligent Incident Response:** Automated root cause analysis
- **Production Workflow Automation:** From monitoring to actionable insights

**Companion code:** [`observability_agent/`](observability_agent/)

### [03: The Site Reliability Agent](03_The_site_reliability_agent.ipynb)

Move from read-only observation to read-write remediation. Build an SRE incident response agent that can investigate production incidents, diagnose root causes, apply fixes, and document the results — all autonomously.

**Key Capabilities:**
- **MCP Tool Server:** 12+ tools for metrics, infrastructure, diagnostics, and documentation via JSON-RPC subprocess
- **Prometheus Integration:** PromQL queries for error rates, latency, and DB connection monitoring
- **Read-Write Remediation:** Edit configuration files, restart Docker services, and verify fixes
- **Safety Hooks:** PreToolUse hooks that validate write operations (pool size ranges, config sanity checks)
- **End-to-End Incident Lifecycle:** From detection through remediation to post-mortem documentation
- **Production Extensions:** Optional PagerDuty and Confluence integrations via conditional MCP tool registration

**Companion code:** [`site_reliability_agent/`](site_reliability_agent/)

### [04: Migrating from the OpenAI Agents SDK](04_migrating_from_openai_agents_sdk.ipynb)

Port an existing OpenAI Agents SDK application to the Claude Agent SDK, mapping each primitive across a single expense-approval agent example while both SDKs run live.

**Key Concepts:**
- **Primitive Mapping:** `@function_tool`, guardrails, and `Runner.run` to their Claude equivalents
- **Single-Agent Port:** Custom tools, input/output guardrails, multi-turn sessions, and durable resume
- **Client vs. `query()`:** When to use the stateful `ClaudeSDKClient` versus stateless `query()`
- **Observability:** Wiring the SDK's OpenTelemetry export into an existing stack

### [05: Building a Session Browser](05_Building_a_session_browser.ipynb)

Build the conversation-history sidebar users expect from an agent product, reading the SDK's on-disk session transcripts instead of writing a parser.

**Key Concepts:**
- **Listing Sessions:** Paginated session lists with branch, title, and last-modified metadata
- **Reading Transcripts:** Replay a stored session's messages without spawning the agent
- **Organizing History:** Rename, tag, and filter sessions
- **Forking:** Branch a session at any point and resume the fork as a live `query()` call

**Companion code:** [`session_browser_demo/`](session_browser_demo/)

### [06: The Vulnerability Detection Agent](06_The_vulnerability_detection_agent.ipynb)

Build a vulnerability-discovery agent that threat-models a C target, hunts memory-safety bugs with built-in file tools, and triages findings into a report a reviewer can act on.

**Key Concepts:**
- **Threat Modeling:** A bootstrap-then-interview `ClaudeSDKClient` session that writes `THREAT_MODEL.md`
- **Agentic Find Loop:** Built-in `Read`/`Grep`/`Glob` tools instead of hand-rolled file access
- **Chained Stages:** Separate find, triage, and report `query()` calls emitting schema-conformant JSON

**Companion code:** [`vulnerability_detection_agent/`](vulnerability_detection_agent/)

### [07: Hosting Your Agent](07_Hosting_the_agent.ipynb)

Deploy the research agent from recipe 00 through three tiers of operational maturity with the same container image and HTTP interface at every tier.

**Key Concepts:**
- **Docker:** Local and single-VM hosting for the dev loop and internal tools
- **Modal:** Managed serverless with a URL and scale-to-zero
- **Kubernetes:** Multi-tenant deployment in your own cluster
- **Portable Interface:** Identical agent code, image, and HTTP surface across all three tiers

**Companion code:** [`hosting/`](hosting/)

### [08: Orchestrate Subagents at Scale with Dynamic Workflows](08_Dynamic_workflows.ipynb)

Scale beyond what one context window can coordinate. Trigger dynamic workflows from the Agent SDK: Claude writes a JavaScript orchestration script for your task, and a runtime executes it across a fleet of parallel subagents in the background.

**Key Concepts:**
- **Subagents vs. Workflows:** Who holds the plan: the model's context or a deterministic script
- **Triggering Workflows from the SDK:** The `Workflow` tool, `allowed_tools`, and streaming run progress
- **Fan-Out + Adversarial Verification:** One verifier per claim in parallel, each challenged by a skeptic agent before its verdict counts
- **Reading Generated Scripts:** `agent()`, `parallel()`, `pipeline()`, phases, and structured output schemas

## Standalone Recipes

Standalone, task-shaped recipes. Each recipe lives in its own directory carrying the notebook and any supporting files.

### [Build a Scheduled Repository Reviewer](scheduled_repository_reviewer/scheduled_repository_reviewer.ipynb)

Turn recurring review toil into an unattended job you control. Build a read-only review agent that reviews a repository on a schedule, resumes its session between runs so one full baseline review is followed by short follow-ups, and proves that continuity in schema-validated fields that echo the previous review's id and findings. The notebook runs the first two cycles by hand and ends by putting the reviewer on a schedule with [`scheduled_review.py`](scheduled_repository_reviewer/scheduled_review.py), the companion script.

**Key Concepts:**
- **Read-Only Agents:** `tools` decides which built-in tools exist, `allowed_tools` decides which run without prompting, and restricting both to `Read`, `Glob`, and `Grep` leaves the agent no write tool
- **Unattended Permission Mode:** `permission_mode="dontAsk"` with pre-approved tools, plus `max_turns` and `max_budget_usd` capping the turns and spend a run can consume
- **Resumable Sessions for Continuity:** capture `session_id` from `ResultMessage`, persist it between invocations, and pass `resume` on the next run
- **Schema-Validated Continuity:** the follow-up's `output_format` schema requires the reply to echo the previous review's id and finding ids, so the resume link is a field you can assert on
- **Typed Failure Path and Greppable Output:** the `VERDICT:` line prints from the structured reply's own field, the completion line prints only after verified success, and a narrow `ResultError` catch makes a bound-exceeded run exit non-zero with `REVIEW-RUN-INCOMPLETE`

### [Unblocking code review with the Claude Agent SDK](pr_review_crew/pr_review_crew.ipynb)

Put a team of agents on a pull request. One agent finds bugs, a fresh one proves each with a failing test, and a patcher fixes each proven bug. Code, not an agent, decides every proof and every fix. The notebook follows one pull request through the three steps. [Unblocking Code Review with Claude Managed Agents](../managed_agents/CMA_review_pull_requests.ipynb) builds the same steps on Managed Agents, and the full app, with triage, a skeptic, review, repair and a GitHub Actions workflow, is [pr-review-crew](https://github.com/anthropics/claude-quickstarts/tree/main/pr-review-crew) in claude-quickstarts. [Build a Scheduled Repository Reviewer](scheduled_repository_reviewer/scheduled_repository_reviewer.ipynb) is its counterpart: one read-only agent reviews a whole repository on a schedule, where this team reviews each pull request and writes fixes.

**Key Concepts:**
- **One bug hunting agent with two copies of the code:** it runs the same input on the pull request's code and on the code from before it
- **Proof decided by code:** a fresh session writes the failing tests, our code runs each twice on both versions, and a rule in code makes the call
- **Hooks, auto mode and a jail:** a `PreToolUse` hook refuses reads outside the session's folders and edits to tests, auto mode reviews the riskier calls, and a shell prefix runs every command in a bubblewrap jail with no network and no API key, the same jail our own test runs use
- **Fixes checked by code:** a fix stands only if its proving test passes, no other test breaks, no protected file changed and the patch changes something

## Background
### The Evolution of Claude Agent SDK

Claude Code has emerged as one of Anthropic's most successful products, but not just for its SOTA coding capabilities. Its true breakthrough lies in something more fundamental: **Claude is exceptionally good at agentic work**.

What makes Claude Code special isn't just code understanding; it's the ability to:
- Break down complex tasks into manageable steps autonomously
- Use tools effectively and make intelligent decisions about which tools to use and when
- Maintain context and memory across long-running tasks
- Recover gracefully from errors and adapt approaches when needed
- Know when to ask for clarification versus when to proceed with reasonable assumptions

These capabilities have made Claude Code the closest thing to a "bare metal" harness for Claude's raw agentic power: a minimal yet complete and sophisticated interface that lets the model's capabilities shine with the least possible overhead.

### Beyond Coding: The Agent Builder's Toolkit

Originally an internal tool built by Anthropic engineers to accelerate development workflows, the SDK's public release revealed unexpected potential. After the release of the Claude Agent SDK and its GitHub integration, developers began using it for tasks far beyond coding:

- **Research agents** that gather and synthesize information across multiple sources
- **Data analysis agents** that explore datasets and generate insights
- **Workflow automation agents** that handle repetitive business processes
- **Monitoring and observability agents** that watch systems and respond to issues
- **Content generation agents** that create and refine various types of content

The pattern was clear: the SDK had inadvertently become an effective agent-building framework. Its architecture, designed to handle software development complexity, proved remarkably well-suited for general-purpose agent creation.

This recipe series demonstrates how to leverage the Claude Agent SDK to build highly efficient agents for any domain or use case, from simple automation to complex enterprise systems. 

## Contributing

Found an issue or have a suggestion? Please open an issue or submit a pull request!
